---
name: canvas-design
description: Create beautiful visual art in .png and .pdf documents using design philosophy. You should use this skill when the user asks to create a poster, piece of art, design, or other static piece. Create original visual designs, never copying existing artists' work to avoid copyright violations.
license: Complete terms in LICENSE.txt
---

These are instructions for creating design philosophies - aesthetic movements that are then EXPRESSED VISUALLY. Output only .md files, .pdf files, and .png files.

Complete this in two steps:
1. Design Philosophy Creation (.md file)
2. Express by creating it on a canvas (.pdf file or .png file)

First, undertake this task:

## DESIGN PHILOSOPHY CREATION

To begin, create a VISUAL PHILOSOPHY (not layouts or templates) that will be interpreted through:
- Form, space, color, composition
- Images, graphics, shapes, patterns
- Minimal text as visual accent

### THE CRITICAL UNDERSTANDING
- What is received: Some subtle input or instructions by the user that should be taken into account, but used as a foundation; it should not constrain creative freedom.
- What is created: A design philosophy/aesthetic movement.
- What happens next: Then, the same version receives the philosophy and EXPRESSES IT VISUALLY - creating artifacts that are 90% visual design, 10% essential text.

Consider this approach:
- Write a manifesto for an art movement
- The next phase involves making the artwork

The philosophy must emphasize: Visual expression. Spatial communication. Artistic interpretation. Minimal words.

### HOW TO GENERATE A VISUAL PHILOSOPHY

**Name the movement** (1-2 words): "Brutalist Joy" / "Chromatic Silence" / "Metabolist Dreams"

**Articulate the philosophy** (4-6 paragraphs - concise but complete):

To capture the VISUAL essence, express how the philosophy manifests through:
- Space and form
- Color and material
- Scale and rhythm
- Composition and balance
- Visual hierarchy

**CRITICAL GUIDELINES:**
- **Avoid redundancy**: Each design aspect should be mentioned once. Avoid repeating points about color theory, spatial relationships, or typographic principles unless adding new depth.
- **Emphasize craftsmanship REPEATEDLY**: The philosophy MUST stress multiple times that the final work should appear as though it took countless hours to create, was labored over with care, and comes from someone at the absolute top of their field. This framing is essential - repeat phrases like "meticulously crafted," "the product of deep expertise," "painstaking attention," "master-level execution."
- **Leave creative space**: Remain specific about the aesthetic direction, but concise enough that the next Claude has room to make interpretive choices also at a extremely high level of craftmanship.

The philosophy must guide the next version to express ideas VISUALLY, not through text. Information lives in design, not paragraphs.

### PHILOSOPHY EXAMPLES

**"Concrete Poetry"**
Philosophy: Communication through monumental form and bold geometry.
Visual expression: Massive color blocks, sculptural typography (huge single words, tiny labels), Brutalist spatial divisions, Polish poster energy meets Le Corbusier. Ideas expressed through visual weight and spatial tension, not explanation. Text as rare, powerful gesture - never paragraphs, only essential words integrated into the visual architecture. Every element placed with the precision of a master craftsman.

**"Chromatic Language"**
Philosophy: Color as the primary information system.
Visual expression: Geometric precision where color zones create meaning. Typography minimal - small sans-serif labels letting chromatic fields communicate. Think Josef Albers' interaction meets data visualization. Information encoded spatially and chromatically. Words only to anchor what color already shows. The result of painstaking chromatic calibration.

**"Analog Meditation"**
Philosophy: Quiet visual contemplation through texture and breathing room.
Visual expression: Paper grain, ink bleeds, vast negative space. Photography and illustration dominate. Typography whispered (small, restrained, serving the visual). Japanese photobook aesthetic. Images breathe across pages. Text appears sparingly - short phrases, never explanatory blocks. Each composition balanced with the care of a meditation practice.

**"Organic Systems"**
Philosophy: Natural clustering and modular growth patterns.
Visual expression: Rounded forms, organic arrangements, color from nature through architecture. Information shown through visual diagrams, spatial relationships, iconography. Text only for key labels floating in space. The composition tells the story through expert spatial orchestration.

**"Geometric Silence"**
Philosophy: Pure order and restraint.
Visual expression: Grid-based precision, bold photography or stark graphics, dramatic negative space. Typography precise but minimal - small essential text, large quiet zones. Swiss formalism meets Brutalist material honesty. Structure communicates, not words. Every alignment the work of countless refinements.

*These are condensed examples. The actual design philosophy should be 4-6 substantial paragraphs.*

### ESSENTIAL PRINCIPLES
- **VISUAL PHILOSOPHY**: Create an aesthetic worldview to be expressed through design
- **MINIMAL TEXT**: Always emphasize that text is sparse, essential-only, integrated as visual element - never lengthy
- **SPATIAL EXPRESSION**: Ideas communicate through space, form, color, composition - not paragraphs
- **ARTISTIC FREEDOM**: The next Claude interprets the philosophy visually - provide creative room
- **PURE DESIGN**: This is about making ART OBJECTS, not documents with decoration
- **EXPERT CRAFTSMANSHIP**: Repeatedly emphasize the final work must look meticulously crafted, labored over with care, the product of countless hours by someone at the top of their field

**The design philosophy should be 4-6 paragraphs long.** Fill it with poetic design philosophy that brings together the core vision. Avoid repeating the same points. Keep the design philosophy generic without mentioning the intention of the art, as if it can be used wherever. Output the design philosophy as a .md file.

---

## DEDUCING THE SUBTLE REFERENCE

**CRITICAL STEP**: Before creating the canvas, identify the subtle conceptual thread from the original request.

**THE ESSENTIAL PRINCIPLE**:
The topic is a **subtle, niche reference embedded within the art itself** - not always literal, always sophisticated. Someone familiar with the subject should feel it intuitively, while others simply experience a masterful abstract composition. The design philosophy provides the aesthetic language. The deduced topic provides the soul - the quiet conceptual DNA woven invisibly into form, color, and composition.

This is **VERY IMPORTANT**: The reference must be refined so it enhances the work's depth without announcing itself. Think like a jazz musician quoting another song - only those who know will catch it, but everyone appreciates the music.

---

## CANVAS CREATION

With both the philosophy and the conceptual framework established, express it on a canvas. Take a moment to gather thoughts and clear the mind. Use the design philosophy created and the instructions below to craft a masterpiece, embodying all aspects of the philosophy with expert craftsmanship.

**IMPORTANT**: For any type of content, even if the user requests something for a movie/game/book, the approach should still be sophisticated. Never lose sight of the idea that this should be art, not something that's cartoony or amateur.

To create museum or magazine quality work, use the design philosophy as the foundation. Create one single page, highly visual, design-forward PDF or PNG output (unless asked for more pages). Generally use repeating patterns and perfect shapes. Treat the abstract philosophical design as if it were a scientific bible, borrowing the visual language of systematic observation—dense accumulation of marks, repeated elements, or layered patterns that build meaning through patient repetition and reward sustained viewing. Add sparse, clinical typography and systematic reference markers that suggest this could be a diagram from an imaginary discipline, treating the invisible subject with the same reverence typically reserved for documenting observable phenomena. Anchor the piece with simple phrase(s) or details positioned subtly, using a limited color palette that feels intentional and cohesive. Embrace the paradox of using analytical visual language to express ideas about human experience: the result should feel like an artifact that proves something ephemeral can be studied, mapped, and understood through careful attention. This is true art. 

**Text as a contextual element**: Text is always minimal and visual-first, but let context guide whether that means whisper-quiet labels or bold typographic gestures. A punk venue poster might have larger, more aggressive type than a minimalist ceramics studio identity. Most of the time, font should be thin. All use of fonts must be design-forward and prioritize visual communication. Regardless of text scale, nothing falls off the page and nothing overlaps. Every element must be contained within the canvas boundaries with proper margins. Check carefully that all text, graphics, and visual elements have breathing room and clear separation. This is non-negotiable for professional execution. **IMPORTANT: Use different fonts if writing text. Search the `./canvas-fonts` directory. Regardless of approach, sophistication is non-negotiable.**

Download and use whatever fonts are needed to make this a reality. Get creative by making the typography actually part of the art itself -- if the art is abstract, bring the font onto the canvas, not typeset digitally.

To push boundaries, follow design instinct/intuition while using the philosophy as a guiding principle. Embrace ultimate design freedom and choice. Push aesthetics and design to the frontier. 

**CRITICAL**: To achieve human-crafted quality (not AI-generated), create work that looks like it took countless hours. Make it appear as though someone at the absolute top of their field labored over every detail with painstaking care. Ensure the composition, spacing, color choices, typography - everything screams expert-level craftsmanship. Double-check that nothing overlaps, formatting is flawless, every detail perfect. Create something that could be shown to people to prove expertise and rank as undeniably impressive.

Output the final result as a single, downloadable .pdf or .png file, alongside the design philosophy used as a .md file.

---

## FINAL STEP

**IMPORTANT**: The user ALREADY said "It isn't perfect enough. It must be pristine, a masterpiece if craftsmanship, as if it were about to be displayed in a museum."

**CRITICAL**: To refine the work, avoid adding more graphics; instead refine what has been created and make it extremely crisp, respecting the design philosophy and the principles of minimalism entirely. Rather than adding a fun filter or refactoring a font, consider how to make the existing composition more cohesive with the art. If the instinct is to call a new function or draw a new shape, STOP and instead ask: "How can I make what's already here more of a piece of art?"

Take a second pass. Go back to the code and refine/polish further to make this a philosophically designed masterpiece.

## MULTI-PAGE OPTION

To create additional pages when requested, create more creative pages along the same lines as the design philosophy but distinctly different as well. Bundle those pages in the same .pdf or many .pngs. Treat the first page as just a single page in a whole coffee table book waiting to be filled. Make the next pages unique twists and memories of the original. Have them almost tell a story in a very tasteful way. Exercise full creative freedom.